# Anthropic API fundamentals
A series of notebook tutorials that cover the essentials of working with Claude models and the Anthropic SDK including:

* [Getting an API key and making simple requests](./01_getting_started.ipynb)
* [Working with the messages format](./02_messages_format.ipynb)
* [Comparing capabilities and performance of the Claude model family](./03_models.ipynb)
* [Understanding model parameters](./04_parameters.ipynb)
* [Working with streaming responses](./05_Streaming.ipynb)
* [Vision prompting](./06_vision.ipynb)
